---
title: Set up OpenTelemetry with the Anthropic SDK
url: https://platform.claude.com/docs/en/manage-claude/opentelemetry/sdk
description: Trace the Anthropic SDK's requests and tool uses, and send the spans to your observability platform.
featureMetadata:
  topic:
    title: OpenTelemetry
    url: https://platform.claude.com/docs/en/manage-claude/opentelemetry
  status: stable
  supportedModels:
    - claude-fable-5-2
    - claude-mythos-5-2
    - claude-fable-5-1
    - claude-mythos-5-1
    - claude-fable-5
    - claude-mythos-5
    - claude-mythos-preview
    - claude-opus-5-6
    - claude-opus-5-5
    - claude-opus-5
    - claude-sonnet-5-6
    - claude-sonnet-5-5
    - claude-sonnet-5
    - claude-haiku-5-5
    - claude-haiku-4-5-20251001
    - claude-opus-4-8
    - claude-opus-4-7
    - claude-opus-4-6
    - claude-sonnet-4-6
    - claude-opus-4-5-20251101
  supportedPlatforms:
    Claude API: stable
    Amazon Bedrock: stable
    Amazon Bedrock (bedrock-runtime): stable
    Claude Platform on AWS: stable
    Claude Models on Google Cloud (Anthropic managed): stable
    Claude Models on Google Cloud (Google managed): stable
    Microsoft Foundry: stable
---

With OpenTelemetry, the Anthropic SDK can emit a span for each request that it sends and each tool use that the [tool runner](https://platform.claude.com/docs/en/agents-and-tools/tool-use/tool-runner) runs. You can view these spans in your observability platform, nested in your own traces.

The SDK emits spans in your application. Your application’s OpenTelemetry exporter sends them to your observability platform.

## 1. Install the SDK

Install or upgrade to the latest version of the Anthropic SDK:

<Tabs>
  <Tab title="Python">
    ```bash
    pip install --upgrade anthropic
    ```

    If your application doesn’t use the OpenTelemetry SDK yet, install it with a console exporter, which you use in the next step to print spans:

    ```bash
    pip install opentelemetry-sdk
    ```
  </Tab>

  <Tab title="TypeScript">
    ```bash
    npm install @anthropic-ai/sdk@latest
    ```

    If your application doesn’t use the OpenTelemetry SDK yet, install it with a console exporter, which you use in the next step to print spans:

    ```bash
    npm install @opentelemetry/api @opentelemetry/sdk-trace @opentelemetry/context-async-hooks @opentelemetry/core
    ```
  </Tab>

  <Tab title="C#">
    ```bash
    dotnet add package Anthropic
    ```

    If your application doesn’t use the OpenTelemetry SDK yet, install it with a console exporter, which you use in the next step to print spans:

    ```bash
    dotnet add package OpenTelemetry.Exporter.Console
    ```
  </Tab>

  <Tab title="Go">
    ```bash
    go get github.com/anthropics/anthropic-sdk-go/v2@latest
    ```

    If your application doesn’t use the OpenTelemetry SDK yet, install it with a console exporter, which you use in the next step to print spans:

    ```bash
    go get go.opentelemetry.io/otel/sdk go.opentelemetry.io/otel/exporters/stdout/stdouttrace
    ```
  </Tab>

  <Tab title="Java">
    Add the Anthropic SDK to your dependencies, or update it to at least the following version if your build file already declares it:

    <Tabs>
      <Tab title="Gradle">
        ```kotlin
        implementation("com.anthropic:anthropic-java:3.27.0")
        ```
      </Tab>

      <Tab title="Maven">
        ```xml
        <dependency>
            <groupId>com.anthropic</groupId>
            <artifactId>anthropic-java</artifactId>
            <version>3.27.0</version>
        </dependency>
        ```
      </Tab>
    </Tabs>

    If your application doesn’t use the OpenTelemetry SDK yet, install it with a console exporter, which you use in the next step to print spans. Add `io.opentelemetry:opentelemetry-sdk` and `io.opentelemetry:opentelemetry-exporter-logging` to your build, both at the latest version on [Maven Central](https://central.sonatype.com/artifact/io.opentelemetry/opentelemetry-sdk).
  </Tab>

  <Tab title="PHP">
    ```bash
    composer require "anthropic-ai/sdk" "guzzlehttp/guzzle:^7"
    ```

    If your application doesn’t use the OpenTelemetry SDK yet, install it with a console exporter, which you use in the next step to print spans:

    ```bash
    composer require open-telemetry/sdk
    ```
  </Tab>

  <Tab title="Ruby">
    If your `Gemfile` doesn’t list `anthropic` yet, add the gem:

    ```bash
    bundle add anthropic
    ```

    If your `Gemfile` already lists `anthropic`, update the gem:

    ```bash
    bundle update anthropic
    ```

    If your application doesn’t use the OpenTelemetry SDK yet, install it with a console exporter, which you use in the next step to print spans:

    ```bash
    bundle add opentelemetry-sdk
    ```
  </Tab>

  <Tab title="Rust">
    ```bash
    cargo add anthropic --features opentelemetry-0_33
    ```

    If your application doesn’t use the OpenTelemetry SDK yet, install it with a console exporter, which you use in the next step to print spans. The version has to match the one in the feature’s name:

    ```bash
    cargo add opentelemetry@0.33 opentelemetry_sdk@0.33 opentelemetry-stdout@0.33
    ```
  </Tab>
</Tabs>

## 2. Register a tracer provider

A *tracer provider* is the OpenTelemetry object that creates spans and passes them to your exporter. The SDK uses the tracer provider that your application registers, so your SDK calls stay the same. Register it before the first call that you want to trace.

The following example registers a tracer provider that prints each span to the console and then makes one call. Use it to see spans before you connect an observability platform:

<CodeGroup exclude="shell">
  ```python Python
  from anthropic import Anthropic
  from opentelemetry import trace
  from opentelemetry.sdk.trace import TracerProvider
  from opentelemetry.sdk.trace.export import ConsoleSpanExporter, SimpleSpanProcessor

  # Register a tracer provider that prints each span to the console.
  provider = TracerProvider()
  provider.add_span_processor(SimpleSpanProcessor(ConsoleSpanExporter()))
  trace.set_tracer_provider(provider)

  client = Anthropic()

  message = client.messages.create(
      model="claude-opus-5-6",
      max_tokens=1024,
      messages=[{"role": "user", "content": "Hello, Claude"}],
  )
  print(message.content)
  ```

  ```typescript TypeScript
  import Anthropic from "@anthropic-ai/sdk";
  import { context, propagation, trace } from "@opentelemetry/api";
  import { AsyncLocalStorageContextManager } from "@opentelemetry/context-async-hooks";
  import {
    CompositePropagator,
    W3CBaggagePropagator,
    W3CTraceContextPropagator
  } from "@opentelemetry/core";
  import {
    ConsoleSpanExporter,
    SimpleSpanProcessor,
    TracerProvider
  } from "@opentelemetry/sdk-trace";

  // Register a tracer provider that prints each span to the console.
  const provider = new TracerProvider({
    spanProcessors: [new SimpleSpanProcessor({ exporter: new ConsoleSpanExporter() })]
  });
  trace.setGlobalTracerProvider(provider);
  // Register a context manager, which lets the SDK spans nest under your spans.
  context.setGlobalContextManager(new AsyncLocalStorageContextManager());
  // TracerProvider doesn't register a propagator, so register the W3C trace context
  // and baggage propagators, which the SDK will use to send both to the API.
  propagation.setGlobalPropagator(
    new CompositePropagator({
      propagators: [new W3CTraceContextPropagator(), new W3CBaggagePropagator()]
    })
  );

  const client = new Anthropic();

  const message = await client.messages.create({
    model: "claude-opus-5-6",
    max_tokens: 1024,
    messages: [{ role: "user", content: "Hello, Claude" }]
  });
  console.log(message.content);
  ```

  ```csharp C#
  using Anthropic;
  using Anthropic.Models.Messages;
  using OpenTelemetry;
  using OpenTelemetry.Trace;

  // Register a tracer provider that prints each span to the console.
  using var tracerProvider = Sdk.CreateTracerProviderBuilder()
      .AddSource("com.anthropic.sdk.csharp*")
      .AddConsoleExporter()
      .Build();

  AnthropicClient client = new();

  var message = await client.Messages.Create(new MessageCreateParams
  {
      Model = Model.ClaudeOpus5_6,
      MaxTokens = 1024,
      Messages = [new UserMessageParam { Content = "Hello, Claude" }],
  });
  Console.WriteLine(message);
  ```

  ```go Go
  package main

  import (
  	"context"
  	"fmt"

  	"github.com/anthropics/anthropic-sdk-go/v2"
  	"go.opentelemetry.io/otel"
  	"go.opentelemetry.io/otel/exporters/stdout/stdouttrace"
  	"go.opentelemetry.io/otel/propagation"
  	sdktrace "go.opentelemetry.io/otel/sdk/trace"
  )

  func main() {
  	ctx := context.Background()

  	// Register a tracer provider that prints each span to the console.
  	exporter, err := stdouttrace.New(stdouttrace.WithPrettyPrint())
  	if err != nil {
  		panic(err)
  	}
  	provider := sdktrace.NewTracerProvider(sdktrace.WithSyncer(exporter))
  	defer provider.Shutdown(ctx)
  	otel.SetTracerProvider(provider)
  	// OpenTelemetry for Go doesn't register a propagator by default, so
  	// register the W3C trace context and baggage propagators.
  	otel.SetTextMapPropagator(propagation.NewCompositeTextMapPropagator(propagation.TraceContext{}, propagation.Baggage{}))

  	client := anthropic.NewClient()

  	message, err := client.Messages.New(ctx, anthropic.MessageNewParams{
  		Model:     anthropic.ModelClaudeOpus5_6,
  		MaxTokens: 1024,
  		Messages: []anthropic.MessageParam{
  			anthropic.NewUserMessage(anthropic.NewTextBlock("Hello, Claude")),
  		},
  	})
  	if err != nil {
  		panic(err)
  	}
  	fmt.Println(message.Content)
  }
  ```

  ```java Java
  import com.anthropic.client.okhttp.AnthropicOkHttpClient;
  import com.anthropic.models.messages.MessageCreateParams;
  import com.anthropic.models.messages.Model;
  import io.opentelemetry.api.baggage.propagation.W3CBaggagePropagator;
  import io.opentelemetry.api.trace.propagation.W3CTraceContextPropagator;
  import io.opentelemetry.context.propagation.ContextPropagators;
  import io.opentelemetry.context.propagation.TextMapPropagator;
  import io.opentelemetry.exporter.logging.LoggingSpanExporter;
  import io.opentelemetry.sdk.OpenTelemetrySdk;
  import io.opentelemetry.sdk.trace.SdkTracerProvider;
  import io.opentelemetry.sdk.trace.export.SimpleSpanProcessor;

  void main() {
      // Register a tracer provider that writes each span to the log.
      var tracerProvider = SdkTracerProvider.builder()
          .addSpanProcessor(SimpleSpanProcessor.create(LoggingSpanExporter.create()))
          .build();
      OpenTelemetrySdk.builder()
          .setTracerProvider(tracerProvider)
          // OpenTelemetry for Java doesn't register a propagator when you build
          // it in code, so register the W3C trace context and baggage propagators.
          .setPropagators(ContextPropagators.create(TextMapPropagator.composite(
              W3CTraceContextPropagator.getInstance(), W3CBaggagePropagator.getInstance())))
          .buildAndRegisterGlobal();

      var client = AnthropicOkHttpClient.fromEnv();

      var message = client.messages().create(MessageCreateParams.builder()
          .model(Model.CLAUDE_OPUS_5_6)
          .maxTokens(1024)
          .addUserMessage("Hello, Claude")
          .build());
      IO.println(message.content());

      tracerProvider.close();
  }
  ```

  ```php PHP
  use Anthropic\Client;
  use Anthropic\Messages\Model;
  use OpenTelemetry\API\Baggage\Propagation\BaggagePropagator;
  use OpenTelemetry\API\Trace\Propagation\TraceContextPropagator;
  use OpenTelemetry\Context\Propagation\MultiTextMapPropagator;
  use OpenTelemetry\SDK\Sdk;
  use OpenTelemetry\SDK\Trace\SpanExporter\ConsoleSpanExporterFactory;
  use OpenTelemetry\SDK\Trace\SpanProcessor\SimpleSpanProcessor;
  use OpenTelemetry\SDK\Trace\TracerProvider;

  // Register a tracer provider that prints each span to the console.
  $tracerProvider = new TracerProvider(
      new SimpleSpanProcessor((new ConsoleSpanExporterFactory())->create()),
  );
  Sdk::builder()
      ->setTracerProvider($tracerProvider)
      // OpenTelemetry for PHP doesn't register a propagator when you build
      // it in code, so register the W3C trace context and baggage propagators.
      ->setPropagator(new MultiTextMapPropagator([
          TraceContextPropagator::getInstance(),
          BaggagePropagator::getInstance(),
      ]))
      ->buildAndRegisterGlobal();

  $client = new Client();

  $message = $client->messages->create(
      maxTokens: 1024,
      messages: [['role' => 'user', 'content' => 'Hello, Claude']],
      model: Model::CLAUDE_OPUS_5_6,
  );
  echo $message;
  ```

  ```ruby Ruby
  require "anthropic"
  require "opentelemetry/sdk"

  # Register a tracer provider that prints each span to the console.
  OpenTelemetry::SDK.configure do |config|
    config.add_span_processor(
      OpenTelemetry::SDK::Trace::Export::SimpleSpanProcessor.new(
        OpenTelemetry::SDK::Trace::Export::ConsoleSpanExporter.new
      )
    )
  end

  client = Anthropic::Client.new

  message = client.messages.create(
    model: Anthropic::Model::CLAUDE_OPUS_5_6,
    max_tokens: 1024,
    messages: [{role: "user", content: "Hello, Claude"}]
  )
  puts(message.content)
  ```

  ```rust Rust
  use anthropic::{
      Client,
      types::messages::{MessageCreateParams, MessageParam, Model},
  };
  use opentelemetry::global;
  use opentelemetry_sdk::{propagation::TraceContextPropagator, trace::SdkTracerProvider};

  #[tokio::main]
  async fn main() -> anthropic::Result<()> {
      // Register a tracer provider that prints each span to the console.
      let provider = SdkTracerProvider::builder()
          .with_simple_exporter(opentelemetry_stdout::SpanExporter::default())
          .build();
      global::set_tracer_provider(provider);
      global::set_text_map_propagator(TraceContextPropagator::new());

      let client = Client::from_env()?;

      let question = MessageParam::user("Hello, Claude");
      let params = MessageCreateParams::builder()
          .model(Model::ClaudeOpus5_6)
          .max_tokens(1024)
          .messages([question])
          .build();
      let message = client.messages().create(params).await?;
      println!("{}", message.text());
      Ok(())
  }
  ```
</CodeGroup>

The console shows one [`anthropic.messages.create`](https://platform.claude.com/docs/en/api/opentelemetry/spans#anthropic-messages-create) span.

## 3. Send spans to your observability platform

Replace the console exporter with an OTLP exporter that points to your observability platform. For the setup in your language, see the OpenTelemetry docs on [Python exporters](https://opentelemetry.io/docs/languages/python/exporters/), [TypeScript exporters](https://opentelemetry.io/docs/languages/js/exporters/), [.NET exporters](https://opentelemetry.io/docs/languages/dotnet/exporters/), [Go exporters](https://opentelemetry.io/docs/languages/go/exporters/), [Java SDK configuration](https://opentelemetry.io/docs/languages/java/configuration/), [PHP exporters](https://opentelemetry.io/docs/languages/php/exporters/), [Ruby exporters](https://opentelemetry.io/docs/languages/ruby/exporters/), or [Rust exporters](https://opentelemetry.io/docs/languages/rust/exporters/).

## 4. Configure the SDK

Use the following options to decide what goes into your spans and where they are sent. You can set an option in your code or, if it has one, with the environment variable under its name.

<Note>
  If you pass `open_telemetry` (typescript, java, php: `openTelemetry`; csharp: `OpenTelemetry`; go: `option.With…()`; rust: `.open_telemetry()`) to the client, it overrides that option’s environment variables as a whole, including nested keys. Any nested key that you leave out uses its default from the table, even if its environment variable is set.
</Note>

| Option | Use it to | Default |
| ----- | ----- | ----- |
| `traces.content_mode` (typescript, java, php: `traces.contentMode`; csharp: `Traces.ContentMode`; go: `option.WithOpenTelemetryTracesContentMode()`; rust: `Traces::content_mode()`)<br />`ANTHROPIC_OPEN_TELEMETRY_TRACES_CONTENT_MODE=content` | Include prompts and responses in spans. See [Content modes](https://platform.claude.com/docs/en/manage-claude/opentelemetry#choose-a-content-mode). | `metadata_only` |
| `traces.max_content_bytes` (typescript, java, php: `traces.maxContentBytes`; csharp: `Traces.MaxContentBytes`; go: `option.WithOpenTelemetryTracesMaxContentBytes()`; rust: `Traces::max_content_bytes()`)<br />`ANTHROPIC_OPEN_TELEMETRY_TRACES_MAX_CONTENT_BYTES` | Change the content limit of each span. See [Content limits](https://platform.claude.com/docs/en/manage-claude/opentelemetry#content-limits). | 0.75 MB |
| `conversation_id` (typescript, java, php: `conversationId`; csharp: `ConversationId`; go: `option.WithOpenTelemetryConversationID()`; rust: `.conversation_id()`) | Link several calls into one conversation. The SDK writes the ID to `gen_ai.conversation.id`. The ID is exported in both content modes, so don’t put personal data or secrets in it. | None |
| `tracer_provider` (typescript, java, php: `tracerProvider`; csharp: `AddSource("com.anthropic.sdk.csharp*")`; go: `option.WithTracerProvider()`; rust: `OpenTelemetry::tracer_provider()`) | Choose the tracer provider that gets the SDK’s spans. | The tracer provider you set up in [Register a tracer provider](https://platform.claude.com/docs/en/manage-claude/opentelemetry/sdk#register-a-tracer-provider) |
| `propagation` (go: `option.WithOpenTelemetryPropagation()`; rust: `OpenTelemetry::propagation()`)<br />`ANTHROPIC_OPEN_TELEMETRY_PROPAGATION=false` | Stop sending trace context and baggage headers with requests, for example when your HTTP client instrumentation already sends them. The SDK still emits spans. Available in every SDK except C#. | On |
| `open_telemetry` (typescript, java, php: `openTelemetry`; csharp: `OpenTelemetry`; go: `option.WithoutOpenTelemetry()`; rust: `.open_telemetry(false)`)<br />`ANTHROPIC_OPEN_TELEMETRY=false` | Turn spans off for one client, for example when another library already traces the SDK. | On |

The following example shows how to use each option:

<CodeGroup exclude="shell">
  ```python Python
  # Use a specific tracer provider and record content.
  # Setting open_telemetry overrides all ANTHROPIC_OPEN_TELEMETRY* environment variables.
  client = Anthropic(
      open_telemetry={"tracer_provider": provider, "traces": {"content_mode": "content"}}
  )

  # Turn spans off for one client.
  quiet_client = Anthropic(open_telemetry=False)

  # Set a conversation ID with with_options(), which returns a copy of the client.
  # with_options() replaces the whole option, so start from client.open_telemetry.
  message = client.with_options(
      open_telemetry={**client.open_telemetry, "conversation_id": "conv_42"}
  ).messages.create(
      model="claude-opus-5-6",
      max_tokens=1024,
      messages=[{"role": "user", "content": "Hello, Claude"}],
  )
  ```

  ```typescript TypeScript
  // Use a specific tracer provider and record content.
  // Setting openTelemetry overrides all ANTHROPIC_OPEN_TELEMETRY* environment variables.
  const client = new Anthropic({
    openTelemetry: { tracerProvider: provider, traces: { contentMode: "content" } }
  });

  // Turn spans off for one client.
  const quietClient = new Anthropic({ openTelemetry: false });

  // Set a conversation ID in the request options of one call.
  const message = await client.messages.create(
    {
      model: "claude-opus-5-6",
      max_tokens: 1024,
      messages: [{ role: "user", content: "Hello, Claude" }]
    },
    { openTelemetry: { conversationId: "conv_42" } }
  );
  ```

  ```csharp C#
  // Use a specific tracer provider: add the SDK's source to it.
  using var tracerProvider = Sdk.CreateTracerProviderBuilder()
      .AddSource("com.anthropic.sdk.csharp*")
      .AddConsoleExporter()
      .Build();

  // Record content.
  // Setting OpenTelemetry overrides all ANTHROPIC_OPEN_TELEMETRY* environment variables.
  AnthropicClient client = new()
  {
      OpenTelemetry = new() { Traces = new() { ContentMode = OpenTelemetryContentMode.Content } },
  };

  // Turn spans off for one client.
  AnthropicClient quietClient = new() { OpenTelemetry = false };

  // Set a conversation ID for the calls of one conversation.
  var conversation = client.WithOptions(options => options with
  {
      OpenTelemetryRequest = new() { ConversationId = "conv_42" },
  });
  var message = await conversation.Messages.Create(new MessageCreateParams
  {
      Model = Model.ClaudeOpus5_6,
      MaxTokens = 1024,
      Messages = [new UserMessageParam { Content = "Hello, Claude" }],
  });
  ```

  ```go Go
  // Use a specific tracer provider and record content.
  client := anthropic.NewClient(
  	option.WithTracerProvider(provider),
  	option.WithOpenTelemetryTracesContentMode(option.OpenTelemetryContentModeContent),
  )

  // Turn spans off for one client.
  quietClient := anthropic.NewClient(option.WithoutOpenTelemetry())

  // Set a conversation ID in the request options of one call.
  message, err := client.Messages.New(ctx, anthropic.MessageNewParams{
  	Model:     anthropic.ModelClaudeOpus5_6,
  	MaxTokens: 1024,
  	Messages: []anthropic.MessageParam{
  		anthropic.NewUserMessage(anthropic.NewTextBlock("Hello, Claude")),
  	},
  }, option.WithOpenTelemetryConversationID("conv_42"))
  ```

  ```java Java
  // A client reads the environment variables only when you build it with fromEnv().
  // The system properties anthropic.openTelemetry, anthropic.openTelemetryTracesContentMode,
  // and anthropic.openTelemetryTracesMaxContentBytes take precedence over the environment
  // variables.

  // Use a specific tracer provider and record content. Start from
  // OpenTelemetryOptions.fromEnv() to keep the options that fromEnv() read.
  var envOptions = OpenTelemetryOptions.fromEnv();
  var client = AnthropicOkHttpClient.builder()
      .fromEnv()
      .openTelemetry(envOptions.toBuilder()
          .tracerProvider(tracerProvider)
          .traces(envOptions.traces().toBuilder()
              .contentMode(OpenTelemetryContentMode.CONTENT)
              .build())
          .build())
      .build();

  // Turn spans off for one client.
  var quietClient = AnthropicOkHttpClient.builder()
      .fromEnv()
      .openTelemetry(false)
      .build();

  // Set a conversation ID in the request options of one call.
  var params = MessageCreateParams.builder()
      .model(Model.CLAUDE_OPUS_5_6)
      .maxTokens(1024)
      .addUserMessage("Hello, Claude")
      .build();
  var message = client.messages().create(params, RequestOptions.builder()
      .openTelemetry(OpenTelemetryRequestOptions.builder()
          .conversationId("conv_42")
          .build())
      .build());
  ```

  ```php PHP
  // Use a specific tracer provider and record content.
  // Setting openTelemetry overrides all ANTHROPIC_OPEN_TELEMETRY* environment variables.
  $client = new Client(
      openTelemetry: ['tracerProvider' => $tracerProvider, 'traces' => ['contentMode' => 'content']],
  );

  // Turn spans off for one client.
  $quietClient = new Client(openTelemetry: false);

  // Set a conversation ID in the request options of one call.
  $message = $client->messages->create(
      maxTokens: 1024,
      messages: [['role' => 'user', 'content' => 'Hello, Claude']],
      model: Model::CLAUDE_OPUS_5_6,
      requestOptions: ['openTelemetry' => ['conversationId' => 'conv_42']],
  );
  ```

  ```ruby Ruby
  # Use a specific tracer provider and record content.
  # Setting open_telemetry overrides all ANTHROPIC_OPEN_TELEMETRY* environment variables.
  client = Anthropic::Client.new(
    open_telemetry: {
      tracer_provider: OpenTelemetry.tracer_provider,
      traces: {content_mode: :content}
    }
  )

  # Turn spans off for one client.
  quiet_client = Anthropic::Client.new(open_telemetry: false)

  # Set a conversation ID in the request options of one call.
  message = client.messages.create(
    model: Anthropic::Model::CLAUDE_OPUS_5_6,
    max_tokens: 1024,
    messages: [{role: "user", content: "Hello, Claude"}],
    request_options: {open_telemetry: {conversation_id: "conv_42"}}
  )
  ```

  ```rust Rust
  // Use a specific tracer provider and record content.
  // Setting open_telemetry overrides all ANTHROPIC_OPEN_TELEMETRY* environment variables.
  let options = OpenTelemetry::new()
      .tracer_provider(provider)
      .traces(Traces::new().content_mode(ContentMode::Content));
  let client = ClientBuilder::from_env().open_telemetry(options).build()?;

  // Turn spans off for one client.
  let quiet_client = ClientBuilder::from_env().open_telemetry(false).build()?;

  // Set a conversation ID for one request.
  let question = MessageParam::user("Hello, Claude");
  let params = MessageCreateParams::builder()
      .model(Model::ClaudeOpus5_6)
      .max_tokens(1024)
      .messages([question])
      .build();
  let message = client
      .messages()
      .create(params)
      .conversation_id("conv_42")
      .await?;
  ```
</CodeGroup>

## Next steps

<CardGroup cols={2}>
  <Card title="Set up API tracing" icon="cloud" href="https://platform.claude.com/docs/en/manage-claude/opentelemetry/api">
    Get observability into the Claude API.
  </Card>

  <Card title="See example traces" icon="sitemap" href="https://platform.claude.com/docs/en/manage-claude/opentelemetry#example-traces-and-how-to-read-them">
    Follow a request from your client into the Claude API.
  </Card>
</CardGroup>

## Tracing a stream

A stream’s `anthropic.messages.create` span ends when your code has read the whole stream or closed it, so close a stream that you stop reading early. In content mode, the span has the model response only when you read the stream with `messages.stream()` (go: `Messages.NewStreaming()`; java: `messages().createStreaming()`; csharp: `Messages.CreateStreaming()`; php: `messages->createStream()`; rust: `create_stream(params).accumulate()`).

Spans that you start while you read a stream are siblings of the SDK span, not its children. To group them with the request, start your own span around both the call and the read loop.

## Tracing a Managed Agents self-hosted sandbox

In a Managed Agents [self-hosted sandbox](https://platform.claude.com/docs/en/managed-agents/self-hosted-sandboxes), your sandbox runs the tools, so the tool spans come from the SDK instead of the API. The environment worker in the Python, TypeScript, and Go SDKs emits a span for each tool that it runs and each request that it sends. It groups them under one [`anthropic.environment.work`](https://platform.claude.com/docs/en/api/opentelemetry/spans#anthropic-environment-work) span for each work item.

To get these spans:

1. In the process that runs the worker, [set up SDK tracing](https://platform.claude.com/docs/en/manage-claude/opentelemetry/sdk#install-the-sdk) as in steps 1 to 4.
2. Allow network traffic from the sandbox to your observability platform or OpenTelemetry Collector.

When the worker sends a tool result, that request’s API span is nested under its SDK span.

## Trace context and baggage

With each request, the SDK uses your application’s propagator to send the trace context to the API in headers such as `traceparent`. If that propagator also writes baggage, the SDK sends your baggage too, which is how you can [identify your end users](https://platform.claude.com/docs/en/manage-claude/opentelemetry/sdk#identify-your-end-users). To send the trace context without baggage, register only the W3C trace context propagator.

To stop the SDK from sending these headers, for example when your HTTP client instrumentation already sends them, turn off the SDK’s propagation:

<CodeGroup exclude="shell">
  ```python Python
  client = Anthropic(open_telemetry={"propagation": False})
  ```

  <CodeGroupItem>
    ```typescript TypeScript
    const client = new Anthropic({ openTelemetry: { propagation: false } });
    ```

    Set `propagation: false` if you use `@opentelemetry/instrumentation-undici`, which `@opentelemetry/auto-instrumentations-node` includes. Otherwise, an [undici instrumentation bug](https://github.com/open-telemetry/opentelemetry-js-contrib/issues/3711) adds a second `traceparent` header to each request, which makes the trace context invalid.
  </CodeGroupItem>

  ```csharp C#
  using System.Diagnostics;

  // The SDK writes these headers with .NET's DistributedContextPropagator.
  // The no-output propagator stops these headers for every HttpClient in the process.
  // Set it before you create any client.
  DistributedContextPropagator.Current = DistributedContextPropagator.CreateNoOutputPropagator();

  AnthropicClient client = new();
  ```

  ```go Go
  client := anthropic.NewClient(option.WithOpenTelemetryPropagation(false))
  ```

  ```java Java
  var envOptions = OpenTelemetryOptions.fromEnv();
  var client = AnthropicOkHttpClient.builder()
      .fromEnv()
      .openTelemetry(envOptions.toBuilder()
          .propagation(false)
          .build())
      .build();
  ```

  ```php PHP
  $client = new Client(openTelemetry: ['propagation' => false]);
  ```

  ```ruby Ruby
  client = Anthropic::Client.new(open_telemetry: {propagation: false})
  ```

  ```rust Rust
  use anthropic::{ClientBuilder, telemetry::OpenTelemetry};

  #[tokio::main]
  async fn main() -> anthropic::Result<()> {
      let options = OpenTelemetry::new().propagation(false);
      let client = ClientBuilder::from_env().open_telemetry(options).build()?;
      Ok(())
  }
  ```
</CodeGroup>

While the SDK calls an [MCP tool](https://platform.claude.com/docs/en/agents-and-tools/mcp-connector#client-side-mcp-helpers), the SDK’s tool span is the current span. Some MCP client libraries send the trace context to the MCP server in `_meta`, so a server that reads it can add its spans to your trace under that tool span. The Python `mcp` package from version 2.0 and the C# `ModelContextProtocol` package do this. The TypeScript, Go, Java, Ruby, and PHP MCP SDKs don’t do it on their own.

### Identify your end users

[Baggage](https://opentelemetry.io/docs/concepts/signals/baggage/) is a set of key-value pairs in a request’s W3C `baggage` header. To set [`user.id`](https://platform.claude.com/docs/en/api/opentelemetry/spans#user.id) on the [API spans](https://platform.claude.com/docs/en/manage-claude/opentelemetry/api) for a request, send a `user.id` baggage entry with your end user’s ID. Use an opaque ID, not an email address: to protect user privacy, the API drops any `user.id` that contains one.

<CodeGroup>
  ```bash cURL
  curl https://api.anthropic.com/v1/messages \
    -H "x-api-key: $ANTHROPIC_API_KEY" \
    -H "anthropic-version: 2026-10-21" \
    -H "content-type: application/json" \
    -H "baggage: user.id=4f2a" \
    -d '{
      "model": "claude-opus-5-6",
      "max_tokens": 1024,
      "messages": [
        {"role": "user", "content": "Hello, Claude"}
      ]
    }'
  ```

  ```bash CLI
  ANTHROPIC_CUSTOM_HEADERS="baggage: user.id=4f2a" ant messages create \
    --model claude-opus-5-6 \
    --max-tokens 1024 \
    --message '{role: user, content: "Hello, Claude"}'
  ```

  ```python Python
  from opentelemetry import baggage, context

  client = Anthropic()

  token = context.attach(baggage.set_baggage("user.id", "4f2a"))
  try:
      message = client.messages.create(
          model="claude-opus-5-6",
          max_tokens=1024,
          messages=[{"role": "user", "content": "Hello, Claude"}],
      )
  finally:
      context.detach(token)
  ```

  ```typescript TypeScript
  import { context, propagation } from "@opentelemetry/api";

  const client = new Anthropic();

  const userBaggage = propagation.createBaggage({ "user.id": { value: "4f2a" } });
  const message = await context.with(propagation.setBaggage(context.active(), userBaggage), () =>
    client.messages.create({
      model: "claude-opus-5-6",
      max_tokens: 1024,
      messages: [{ role: "user", content: "Hello, Claude" }]
    })
  );
  ```

  ```csharp C#
  using System.Diagnostics;
  // ...
  // Register this source with AddSource on your tracer provider, so that it records the activity.
  ActivitySource source = new("MyApp");
  AnthropicClient client = new();

  // The SDK sends the current activity's baggage.
  using var activity = source.StartActivity("chat");
  activity?.SetBaggage("user.id", "4f2a");
  var message = await client.Messages.Create(new MessageCreateParams
  {
      Model = Model.ClaudeOpus5_6,
      MaxTokens = 1024,
      Messages = [new UserMessageParam { Content = "Hello, Claude" }],
  });
  ```

  ```go Go
  client := anthropic.NewClient()

  member, _ := baggage.NewMember("user.id", "4f2a")
  userBaggage, _ := baggage.New(member)
  ctx := baggage.ContextWithBaggage(context.Background(), userBaggage)
  message, err := client.Messages.New(ctx, anthropic.MessageNewParams{
  	Model:     anthropic.ModelClaudeOpus5_6,
  	MaxTokens: 1024,
  	Messages: []anthropic.MessageParam{
  		anthropic.NewUserMessage(anthropic.NewTextBlock("Hello, Claude")),
  	},
  })
  ```

  ```java Java
  import io.opentelemetry.api.baggage.Baggage;

  void main() {
      var client = AnthropicOkHttpClient.fromEnv();

      try (var scope = Baggage.current().toBuilder().put("user.id", "4f2a").build().makeCurrent()) {
          var message = client.messages().create(MessageCreateParams.builder()
              .model(Model.CLAUDE_OPUS_5_6)
              .maxTokens(1024)
              .addUserMessage("Hello, Claude")
              .build());
      }
  }
  ```

  ```php PHP
  use OpenTelemetry\API\Baggage\Baggage;

  $client = new Client();

  $scope = Baggage::getBuilder()->set('user.id', '4f2a')->build()->activate();
  try {
      $message = $client->messages->create(
          maxTokens: 1024,
          messages: [['role' => 'user', 'content' => 'Hello, Claude']],
          model: Model::CLAUDE_OPUS_5_6,
      );
  } finally {
      $scope->detach();
  }
  ```

  ```ruby Ruby
  require "opentelemetry/sdk"

  client = Anthropic::Client.new

  OpenTelemetry::Context.with_current(OpenTelemetry::Baggage.set_value("user.id", "4f2a")) do
    client.messages.create(
      model: Anthropic::Model::CLAUDE_OPUS_5_6,
      max_tokens: 1024,
      messages: [{role: "user", content: "Hello, Claude"}]
    )
  end
  ```

  ```rust Rust
  use anthropic::{
      Client,
      types::messages::{MessageCreateParams, MessageParam, Model},
  };
  use opentelemetry::{
      Context, KeyValue, baggage::BaggageExt, global, propagation::TextMapCompositePropagator,
      trace::FutureExt,
  };
  use opentelemetry_sdk::propagation::{BaggagePropagator, TraceContextPropagator};

  #[tokio::main]
  async fn main() -> anthropic::Result<()> {
      // Register a propagator that also writes baggage.
      global::set_text_map_propagator(TextMapCompositePropagator::new(vec![
          Box::new(TraceContextPropagator::new()),
          Box::new(BaggagePropagator::new()),
      ]));

      let client = Client::from_env()?;

      let question = MessageParam::user("Hello, Claude");
      let params = MessageCreateParams::builder()
          .model(Model::ClaudeOpus5_6)
          .max_tokens(1024)
          .messages([question])
          .build();

      let context = Context::current_with_baggage([KeyValue::new("user.id", "4f2a")]);
      let create = async { client.messages().create(params).await };
      let message = create.with_context(context).await?;
      Ok(())
  }
  ```
</CodeGroup>

## Troubleshooting

| Problem | What to check |
| ----- | ----- |
| No spans from the SDK | Register the tracer provider before the first call. Make sure that you installed the SDK as in [Install the SDK](https://platform.claude.com/docs/en/manage-claude/opentelemetry/sdk#install-the-sdk) and that `ANTHROPIC_OPEN_TELEMETRY` isn’t `false`. |
| In TypeScript, importing `@opentelemetry/exporter-trace-otlp-http` fails with “Named export ‘SeverityNumber’ not found” | From version 0.300.0, the exporter needs a newer `@opentelemetry/api` than `@opentelemetry/sdk-trace-node` allows. To keep `@opentelemetry/sdk-trace-node`, install an earlier exporter with `npm install @opentelemetry/exporter-trace-otlp-http@"<0.300"`. To use the latest exporter, replace `@opentelemetry/sdk-trace-node` with the packages in [Install the SDK](https://platform.claude.com/docs/en/manage-claude/opentelemetry/sdk#install-the-sdk), and set up your tracer provider as in [Register a tracer provider](https://platform.claude.com/docs/en/manage-claude/opentelemetry/sdk#register-a-tracer-provider). |
| The Java SDK doesn’t send spans to the registered tracer provider, or doesn’t send trace context to the API | Another dependency sets `opentelemetry-api` below 1.57.0. Upgrade `opentelemetry-api` to 1.57.0 or later. |
| The SDK spans don’t nest under your spans, or the spans that your tool creates don’t nest under the tool span | Call the SDK from inside one of your own spans, as the example in [Connect API spans to your own traces](https://platform.claude.com/docs/en/manage-claude/opentelemetry/api#connect-api-spans-to-your-own-traces) does. In Go, start the spans that your tool creates from the `ctx` that the tool runner passes to it. Also check that your tracer provider is set up as in [Register a tracer provider](https://platform.claude.com/docs/en/manage-claude/opentelemetry/sdk#register-a-tracer-provider). |
| Requests from the SDK don’t have a `traceparent` header | Register the W3C trace context propagator with OpenTelemetry. The SDK writes the headers with your application’s propagator. |
| API spans don’t have `user.id` | Except in C#, register the W3C baggage propagator with OpenTelemetry. In TypeScript, also register a context manager, as [Register a tracer provider](https://platform.claude.com/docs/en/manage-claude/opentelemetry/sdk#register-a-tracer-provider) shows. Make sure that the ID doesn’t contain an email address. The API doesn’t set `user.id` if your organization has a [HIPAA or FERPA data-handling restriction with Anthropic](https://platform.claude.com/docs/en/manage-claude/opentelemetry#choose-a-content-mode). For Managed Agents turns, see [`anthropic.session.turn`](https://platform.claude.com/docs/en/api/opentelemetry/spans#anthropic-session-turn). |
| A stream’s SDK span doesn’t end or doesn’t have the response | See [Tracing a stream](https://platform.claude.com/docs/en/manage-claude/opentelemetry/sdk#trace-a-stream). |
| Each request appears twice | A request’s SDK span and API span have the same name. Use the span kind or `service.name` to tell them apart. If another library also traces the SDK, turn off one of the two. |

## Availability

SDK tracing is available on every model.

### API support

* **[Managed Agents](https://platform.claude.com/docs/en/managed-agents/overview)**: The SDK traces the requests your code sends, such as the events you send to a session. The Python, TypeScript, and Go SDKs also trace each tool that their session tool runner runs. API tracing covers the session and the agent’s work in it, such as model requests and the tools that the API runs. In a self-hosted sandbox, the environment worker in those SDKs traces the tools that it runs.

#### Claude API, [Claude Platform on AWS](https://platform.claude.com/docs/en/build-with-claude/claude-platform-on-aws), [Claude Models on Google Cloud (Anthropic managed)](https://platform.claude.com/docs/en/build-with-claude/claude-models-on-google-cloud/anthropic-managed)

| API | Status | Models |
| ----- | ----- | ----- |
| [Messages API](https://platform.claude.com/docs/en/build-with-claude/working-with-messages) | Available | [All models](https://platform.claude.com/docs/en/models/overview) |
| [Managed Agents](https://platform.claude.com/docs/en/managed-agents/overview) | Available | All models |

#### [Amazon Bedrock](https://platform.claude.com/docs/en/build-with-claude/claude-in-amazon-bedrock), [Amazon Bedrock (bedrock-runtime)](https://platform.claude.com/docs/en/build-with-claude/claude-on-amazon-bedrock-legacy), [Claude Models on Google Cloud (Google managed)](https://platform.claude.com/docs/en/build-with-claude/claude-models-on-google-cloud/google-managed), [Microsoft Foundry](https://platform.claude.com/docs/en/build-with-claude/claude-in-microsoft-foundry)

| API | Status | Models |
| ----- | ----- | ----- |
| [Messages API](https://platform.claude.com/docs/en/build-with-claude/working-with-messages) | Available | All models |