---
title: Set up OpenTelemetry with the Claude API
url: https://platform.claude.com/docs/en/manage-claude/opentelemetry/api
description: Add a destination to send OpenTelemetry traces of your Messages API requests and Managed Agents sessions to your observability platform.
featureMetadata:
  topic:
    title: OpenTelemetry
    url: https://platform.claude.com/docs/en/manage-claude/opentelemetry
  status: stable
  zdr:
    eligibility: eligible
    note: Restrictions apply to [Covered Models](https://platform.claude.com/docs/en/manage-claude/api-and-data-retention#model-specific-data-retention-requirements). Spans have the same ZDR eligibility as the feature that produces them. HIPAA organizations can export metadata. SDK spans go directly from your environment to your exporter. After delivery, the data is held by the service that you chose, outside Anthropic, under that service's retention and access controls.
  supportedModels:
    - claude-fable-5-2
    - claude-mythos-5-2
    - claude-fable-5-1
    - claude-mythos-5-1
    - claude-fable-5
    - claude-mythos-5
    - claude-mythos-preview
    - claude-opus-5-6
    - claude-opus-5-5
    - claude-opus-5
    - claude-sonnet-5-6
    - claude-sonnet-5-5
    - claude-sonnet-5
    - claude-haiku-5-5
    - claude-haiku-4-5-20251001
    - claude-opus-4-8
    - claude-opus-4-7
    - claude-opus-4-6
    - claude-sonnet-4-6
    - claude-opus-4-5-20251101
  supportedPlatforms:
    Claude API: stable
    Claude Platform on AWS: stable
    Claude Models on Google Cloud (Anthropic managed): stable
---

With OpenTelemetry, the Claude API can emit a span for each model request and each tool use that it runs. You can view these spans in your observability platform without changing your code.

To receive these spans, add a *destination*. A destination tells the API your observability platform’s OTLP endpoint and how to authenticate with it.

## What you need

* **The admin role** in a Claude Console organization, to add and change destinations. The developer role can view them.
* **An OTLP/HTTP endpoint** that accepts protobuf encoding at an HTTPS URL on port 443. An [OpenTelemetry Collector](https://opentelemetry.io/docs/collector/)’s OTLP/HTTP receiver listens on port 4318 by default. Set it to accept HTTPS on port 443, or put a load balancer or reverse proxy in front of it.
* **Credentials for the endpoint**, such as an API key.

On Claude Platform on AWS, sign in to the Console through the AWS Console, as [Signing in](https://platform.claude.com/docs/en/build-with-claude/claude-platform-on-aws#signing-in) describes. On Claude Models on Google Cloud (Anthropic managed), your [IAM role](https://platform.claude.com/docs/en/build-with-claude/claude-models-on-google-cloud/anthropic-managed#iam-roles) sets what you can do. `roles/claude.admin` lets you [open the Console](https://platform.claude.com/docs/en/build-with-claude/claude-models-on-google-cloud/anthropic-managed#using-the-claude-console) and add and change destinations. `roles/claude.user` lets you view them with the API.

## 1. Add a destination

<Info>
  When you add a telemetry destination, Anthropic will send traces of Claude Platform activity in your organization to the third-party provider’s OTLP/HTTP endpoint that you specify, in accordance with your provider terms and access controls. After delivery, the data is held by the service that you chose, outside Anthropic, under that service’s retention and access controls.
</Info>

1. In the Console, open your organization’s [OpenTelemetry settings page](https://platform.claude.com/settings/opentelemetry) and click **Add destination**.

2. Configure the destination:

   | Field | What to enter |
   | ----- | ----- |
   | **Provider** | Your observability platform, or **Custom** if it isn’t listed. If you select a listed platform, the Console asks for its details, such as an API key, instead of the **OTLP endpoint URL**, **Request headers**, and **Traces endpoint URL**. |
   | **Name** | Optional. For example, “Acme’s observability platform.” |
   | **OTLP endpoint URL** | The base HTTPS URL of your observability platform’s OTLP/HTTP endpoint, with a hostname, not an IP address. It can have a path prefix, for example `https://gateway.example.com/otlp`. Don’t add `/v1/traces`, because the API adds it. If you set a **Traces endpoint URL**, the API uses that URL instead. |
   | **Request headers** | The headers that the API sends with each request, for example your observability platform’s API key header. Put credentials only in header values. After you save, the Console doesn’t show the values again. |
   | **Span content** | In the **Traces** section. **Metadata only** or **Full content**. See [how the content modes differ](https://platform.claude.com/docs/en/manage-claude/opentelemetry#choose-a-content-mode). |
   | **Workspaces** | The workspaces whose spans the destination receives: **All**, **Selected**, or **All except**. See [Choose workspaces for a destination](https://platform.claude.com/docs/en/manage-claude/opentelemetry/api#choose-workspaces-for-a-destination). |
   | **Traces endpoint URL** | Optional, under **Advanced** in the **Traces** section. The full URL of your observability platform’s traces endpoint, for example `https://gateway.example.com/custom/traces`. Set it when the platform receives traces at a URL other than the OTLP endpoint URL plus `/v1/traces`. It must have the same host as the OTLP endpoint URL. |
   | **Maximum content size in MB** | Optional, under **Advanced** in the **Traces** section when **Span content** is **Full content**. The most content that the API sends in each span. The Console fills it in based on the **Provider** you select. Change it to fit what your observability platform accepts. Leave it empty to send as much as the API allows. See [Content limits](https://platform.claude.com/docs/en/manage-claude/opentelemetry#content-limits). |

3. Click **Add destination** to save.

4. Click **Send test** on the destination’s page, which opens after you save. A message says that the destination received the test span, or how the delivery failed (see [Delivery errors](https://platform.claude.com/docs/en/manage-claude/opentelemetry/api#delivery-errors)).

5. Check that the `anthropic.test` span arrived in your observability platform.

### Admin API and CLI

To add a destination with the [Admin API](https://platform.claude.com/docs/en/manage-claude/admin-api), use admin credentials for your platform:

* **Claude API:** Sign in to the CLI as an admin, or use an [`org:admin` token](https://platform.claude.com/docs/en/manage-claude/wif-admin-api#workload-ci-and-automation) for a service account with the admin role. If a job rotates the credentials in a destination’s headers, have it send that token, not an API key. The API always refuses a Console Admin API key for changes to destinations, and by default it [refuses other API keys](https://platform.claude.com/docs/en/manage-claude/sensitive-actions#allow-api-keys) too. If the API refuses the key, the destination keeps the old credentials, and its deliveries fail once your observability platform revokes them.
* **Claude Platform on AWS:** Sign the requests with your AWS credentials and send them to `https://aws-external-anthropic.{region}.api.aws`, as in [Making requests](https://platform.claude.com/docs/en/build-with-claude/claude-platform-on-aws#making-requests). Your [IAM policy](https://platform.claude.com/docs/en/api/claude-platform-on-aws-iam-actions) determines who can manage destinations.
* **Claude Models on Google Cloud (Anthropic managed):** Use your Google Cloud credentials with the SDK, the CLI, or HTTP requests, as [Making requests on Google Cloud](https://platform.claude.com/docs/en/build-with-claude/claude-models-on-google-cloud/anthropic-managed#making-requests) describes. With the CLI, don’t sign in with `ant auth login`, and clear the CLI credentials that [Credential precedence](https://platform.claude.com/docs/en/build-with-claude/claude-models-on-google-cloud/anthropic-managed#credential-precedence) lists, such as `--profile` and `ANTHROPIC_API_KEY`. For HTTP requests, such as with cURL, use the base URL for organization-level routes, which ends in `/claudeOrganization/invoke`.

<CodeGroup>
  ```bash cURL
  # Sign in once as an admin, which opens a browser.
  ant auth login --admin --profile otel-setup

  curl --fail-with-body -sS "https://api.anthropic.com/v1/organizations/telemetry_destinations" \
    -H "authorization: Bearer $(ant auth print-credentials --profile otel-setup --access-token)" \
    -H "anthropic-version: 2026-10-21" \
    -H "content-type: application/json" \
    -d @- <<'JSON'
  {
    "endpoint_url": "https://gateway.example.com/otlp",
    "headers": {"authorization": "Bearer YOUR_OBSERVABILITY_API_KEY"},
    "traces": {"content_mode": "metadata_only"},
    "workspaces": {"type": "all"}
  }
  JSON
  ```

  ```bash CLI
  # Sign in once as an admin, which opens a browser.
  ant auth login --admin --profile otel-setup
  ant --profile otel-setup organization:telemetry-destinations create <<'YAML'
  endpoint_url: https://gateway.example.com/otlp
  headers:
    authorization: Bearer YOUR_OBSERVABILITY_API_KEY
  traces:
    content_mode: metadata_only
  workspaces:
    type: all
  YAML
  ```

  ```python Python
  client = anthropic.Anthropic()

  destination = client.organization.telemetry_destinations.create(
      endpoint_url="https://gateway.example.com/otlp",
      headers={"authorization": "Bearer YOUR_OBSERVABILITY_API_KEY"},
      traces={"content_mode": "metadata_only"},
      workspaces={"type": "all"},
  )

  print(destination.id)
  ```

  ```typescript TypeScript
  const client = new Anthropic();

  const destination = await client.organization.telemetryDestinations.create({
    endpoint_url: "https://gateway.example.com/otlp",
    headers: { authorization: "Bearer YOUR_OBSERVABILITY_API_KEY" },
    traces: { content_mode: "metadata_only" },
    workspaces: { type: "all" }
  });

  console.log(destination.id);
  ```

  ```csharp C#
  using Anthropic.Models.Organization.TelemetryDestinations;

  AnthropicClient client = new();

  var destination = await client.Organization.TelemetryDestinations.Create(
      new()
      {
          EndpointUrl = "https://gateway.example.com/otlp",
          Headers = new Dictionary<string, string>
          {
              ["authorization"] = "Bearer YOUR_OBSERVABILITY_API_KEY",
          },
          Traces = new() { ContentMode = TelemetryDestinationContentMode.MetadataOnly },
          Workspaces = new TelemetryDestinationWorkspacesAllParams(),
      }
  );

  Console.WriteLine(destination.ID);
  ```

  ```go Go
  client := anthropic.NewClient()

  destination, err := client.Organization.TelemetryDestinations.New(
  	context.Background(),
  	anthropic.OrganizationTelemetryDestinationNewParams{
  		EndpointURL: "https://gateway.example.com/otlp",
  		Headers: map[string]string{
  			"authorization": "Bearer YOUR_OBSERVABILITY_API_KEY",
  		},
  		Traces: anthropic.TelemetryDestinationTracesParams{
  			ContentMode: anthropic.TelemetryDestinationContentModeMetadataOnly,
  		},
  		Workspaces: anthropic.TelemetryDestinationWorkspacesParamsUnion{
  			OfAll: &anthropic.TelemetryDestinationWorkspacesAllParams{},
  		},
  	},
  )
  if err != nil {
  	log.Fatal(err)
  }

  fmt.Println(destination.ID)
  ```

  ```java Java
  import com.anthropic.core.JsonValue;
  import com.anthropic.models.organization.telemetrydestinations.TelemetryDestinationContentMode;
  import com.anthropic.models.organization.telemetrydestinations.TelemetryDestinationCreateParams;
  import com.anthropic.models.organization.telemetrydestinations.TelemetryDestinationTracesParams;
  import com.anthropic.models.organization.telemetrydestinations.TelemetryDestinationWorkspacesAllParams;

  void main() {
      AnthropicClient client = AnthropicOkHttpClient.fromEnv();

      var params = TelemetryDestinationCreateParams.builder()
          .endpointUrl("https://gateway.example.com/otlp")
          .headers(TelemetryDestinationCreateParams.DestinationHeaders.builder()
              .putAdditionalProperty("authorization", JsonValue.from("Bearer YOUR_OBSERVABILITY_API_KEY"))
              .build())
          .traces(TelemetryDestinationTracesParams.builder()
              .contentMode(TelemetryDestinationContentMode.METADATA_ONLY)
              .build())
          .workspaces(TelemetryDestinationWorkspacesAllParams.builder().build())
          .build();
      var destination = client.organization().telemetryDestinations().create(params);

      IO.println(destination.id());
  }
  ```

  ```php PHP
  $client = new Client();

  $destination = $client->organization->telemetryDestinations->create(
      endpointURL: 'https://gateway.example.com/otlp',
      headers: ['authorization' => 'Bearer YOUR_OBSERVABILITY_API_KEY'],
      traces: ['contentMode' => 'metadata_only'],
      workspaces: ['type' => 'all'],
  );

  echo "{$destination->id}\n";
  ```

  ```ruby Ruby
  client = Anthropic::Client.new

  destination = client.organization.telemetry_destinations.create(
    endpoint_url: "https://gateway.example.com/otlp",
    headers: {authorization: "Bearer YOUR_OBSERVABILITY_API_KEY"},
    traces: {content_mode: :metadata_only},
    workspaces: {type: :all}
  )

  puts destination.id
  ```

  ```rust Rust
  // cargo add anthropic --features admin
  use anthropic::{
      Client,
      types::beta::organization::telemetry_destinations::{
          BetaTelemetryDestinationContentMode, BetaTelemetryDestinationTracesParams,
          BetaTelemetryDestinationWorkspacesParams, TelemetryDestinationCreateParams,
      },
  };

  #[tokio::main]
  async fn main() -> anthropic::Result<()> {
      let client = Client::from_env()?;

      let traces = BetaTelemetryDestinationTracesParams::new()
          .content_mode(BetaTelemetryDestinationContentMode::MetadataOnly);
      let params = TelemetryDestinationCreateParams::builder()
          .endpoint_url("https://gateway.example.com/otlp")
          .headers([("authorization", "Bearer YOUR_OBSERVABILITY_API_KEY")])
          .traces(traces)
          .workspaces(BetaTelemetryDestinationWorkspacesParams::all())
          .build();
      let destinations = client.beta().organization().telemetry_destinations();
      let destination = destinations.create(params).await?;

      println!("{}", destination.id);
      Ok(())
  }
  ```

  <CodeGroupItem>
    ```hcl Terraform
    variable "observability_api_key" {
      type      = string
      sensitive = true
      ephemeral = true
    }

    resource "anthropic_beta_telemetry_destination" "otel" {
      endpoint_url = "https://gateway.example.com/otlp"
      headers_wo = {
        authorization = "Bearer ${var.observability_api_key}"
      }
      # Increase to send changed headers
      headers_wo_version = 1
      traces = {
        content_mode = "metadata_only"
      }
      workspaces = {
        all = {}
      }
    }
    ```
  </CodeGroupItem>
</CodeGroup>

Signing in with `--profile` makes that profile the [active profile](https://platform.claude.com/docs/en/manage-claude/wif-reference#active-profile). SDK clients and `ant` commands that don’t name a profile then use it, unless `ANTHROPIC_API_KEY` is set. To switch back, run `ant profile activate` with the profile that was active before. The sign-in prints that profile’s name.

In the request, enter your observability platform’s endpoint URL and headers, and set `traces.max_content_bytes` (csharp, go: `Traces.MaxContentBytes`; java, php: `traces.maxContentBytes`) to a size in bytes that your observability platform accepts (see [Content limits](https://platform.claude.com/docs/en/manage-claude/opentelemetry#content-limits)). To list, test, change, or delete destinations, or to add or remove one workspace, use the other methods of the [telemetry destinations API](https://platform.claude.com/docs/en/api/beta/organization/telemetry_destinations).

## 2. Choose workspaces for a destination

A destination receives the spans of the workspaces that it covers. Choose them when you add the destination. For **Workspaces**, select one of the following:

* **All:** Every workspace in the organization, including the [Default Workspace](https://platform.claude.com/docs/en/manage-claude/workspaces#how-workspaces-work) and workspaces created later.
* **Selected:** Only the workspaces that you select.
* **All except:** Like **All**, but without the workspaces that you select.

For **Selected** or **All except**, select the workspaces in the search box that appears under the options. To change a destination’s workspaces later, click the destination on the [OpenTelemetry settings page](https://platform.claude.com/settings/opentelemetry) in the Console while the **Workspace** filter shows **All**, change its **Workspaces** section, and click **Save**.

If you have the developer role in the organization and the Workspace Admin role in a workspace, you can add that workspace to a **Selected** destination or remove it. Set the **Workspace** filter to that workspace, then open the **More actions** menu in the destination’s row. On Claude Platform on AWS, the Console has no Workspace Admin role. There, your [IAM policy](https://platform.claude.com/docs/en/api/claude-platform-on-aws-iam-actions) determines who can add a workspace to a destination or remove it. An Admin API request on Claude Platform on AWS can include only the workspaces of your AWS account in the Region that the request goes to.

The API sends spans to every enabled destination that covers the [workspace where the request or session runs](https://platform.claude.com/docs/en/manage-claude/workspaces#api-keys-and-resource-scoping).

## 3. Check that spans arrive

1. In the Console, select a workspace that the destination covers and send a Messages API request in [playground](https://platform.claude.com/playground). You can also send a Messages API request from your application or start a Managed Agents session in that workspace. To start a session, you can follow the steps in [Get started with Claude Managed Agents](https://platform.claude.com/docs/en/managed-agents/quickstart).
2. In the Console, on the [OpenTelemetry settings page](https://platform.claude.com/settings/opentelemetry), check that the **Delivery** column shows **Healthy** for the destination. This can take about a minute.
3. In your observability platform, filter on `service.name` = `claude-platform` to find the request’s spans.

If the column shows **Failing**, hover over it to see the last error. To find the likely cause, see [Delivery errors](https://platform.claude.com/docs/en/manage-claude/opentelemetry/api#delivery-errors).

## 4. Connect API spans to your own traces

By default, API spans are in their own traces. Connect them to your application’s traces so that they nest under your own spans.

The API reads each request’s trace context from the W3C [`traceparent` header](https://www.w3.org/TR/trace-context/). If the sampled flag in the header is off, the API doesn’t emit the request’s span or the spans under it.

<Tabs>
  <Tab title="With the Anthropic SDK">
    To connect the API spans, [set up SDK tracing](https://platform.claude.com/docs/en/manage-claude/opentelemetry/sdk) in your application and call the SDK from inside one of your own spans. Your span then contains the SDK span, which contains the API span. Send all of these spans to the same observability platform, so that it can show them as one trace. See the example traces of [a Messages API request](https://platform.claude.com/docs/en/manage-claude/opentelemetry#a-messages-api-request) and [a Managed Agents session](https://platform.claude.com/docs/en/manage-claude/opentelemetry#a-managed-agents-session).

    The following example sends a user message to a session inside your own span:

    <CodeGroup exclude="shell">
      ```python Python
      from opentelemetry import trace

      tracer = trace.get_tracer("my-service")

      with tracer.start_as_current_span("summarize_issues"):
          client.beta.sessions.events.send(
              session.id,
              events=[
                  {
                      "type": "user.message",
                      "content": [{"type": "text", "text": "Summarize the open issues"}],
                  },
              ],
          )
      ```

      ```typescript TypeScript
      import { trace } from "@opentelemetry/api";

      const tracer = trace.getTracer("my-service");

      await tracer.startActiveSpan("summarize_issues", async (span) => {
        try {
          await client.beta.sessions.events.send(session.id, {
            events: [
              {
                type: "user.message",
                content: [{ type: "text", text: "Summarize the open issues" }]
              }
            ]
          });
        } finally {
          span.end();
        }
      });
      ```

      ```csharp C#
      using System.Diagnostics;
      // ...

      // Add this source to your tracer provider, next to com.anthropic.sdk.csharp*.
      var source = new ActivitySource("MyService");

      using (source.StartActivity("summarize_issues"))
      {
          // parameters holds a user.message event.
          await client.Beta.Sessions.Events.Send(session.ID, parameters);
      }
      ```

      ```go Go
      // Pass the context that has your span.
      ctx, span := otel.Tracer("my-service").Start(ctx, "summarize_issues")
      defer span.End()

      // params holds a user.message event.
      _, err := client.Beta.Sessions.Events.Send(ctx, session.ID, params)
      ```

      ```java Java
      Tracer tracer = GlobalOpenTelemetry.getTracer("my-service");
      Span span = tracer.spanBuilder("summarize_issues").startSpan();

      try (Scope scope = span.makeCurrent()) {
          // params holds a user.message event.
          client.beta().sessions().events().send(session.id(), params);
      } finally {
          span.end();
      }
      ```

      ```php PHP
      use OpenTelemetry\API\Globals;

      $tracer = Globals::tracerProvider()->getTracer('my-service');
      $span = $tracer->spanBuilder('summarize_issues')->startSpan();
      $scope = $span->activate();

      try {
          $client->beta->sessions->events->send(
              $session->id,
              events: [
                  [
                      'type' => 'user.message',
                      'content' => [
                          ['type' => 'text', 'text' => 'Summarize the open issues'],
                      ],
                  ],
              ],
          );
      } finally {
          $scope->detach();
          $span->end();
      }
      ```

      ```ruby Ruby
      tracer = OpenTelemetry.tracer_provider.tracer("my-service")

      tracer.in_span("summarize_issues") do
        client.beta.sessions.events.send_(
          session.id,
          events: [
            {
              type: "user.message",
              content: [{type: "text", text: "Summarize the open issues"}]
            }
          ]
        )
      end
      ```

      ```rust Rust
      use anthropic::{
          Client,
          types::beta::sessions::events::{
              BetaManagedAgentsEventParams, BetaManagedAgentsTextBlock, EventSendParams,
          },
      };
      use opentelemetry::{
          Context, global,
          trace::{FutureExt, TraceContextExt, Tracer},
      };

      #[tokio::main]
      async fn main() -> anthropic::Result<()> {
          // ...
          let text = BetaManagedAgentsTextBlock::new("Summarize the open issues");
          let params = EventSendParams::builder()
              .session_id(&session.id)
              .events([BetaManagedAgentsEventParams::user_message([text])])
              .build();

          let span = global::tracer("my-service").start("summarize_issues");
          let send = async { client.beta().sessions().events().send(params).await };
          send.with_context(Context::current_with_span(span)).await?;
          Ok(())
      }
      ```
    </CodeGroup>

    The SDK writes the `traceparent` header with your application’s propagator, and the sampled flag in it follows your sampler. If your application uses a propagator other than W3C trace context, such as B3, also add the W3C trace context propagator.
  </Tab>

  <Tab title="With other clients">
    Copy the current span’s trace context into the request headers, for example when you create a Managed Agents session or send a user message:

    <CodeGroup exclude="shell:CLI">
      ```bash cURL
      # TRACEPARENT is the traceparent of the active span in your own service,
      # for example 00-<trace-id>-<span-id>-01.
      curl -fsSL "https://api.anthropic.com/v1/sessions/$SESSION_ID/events" \
        -H "x-api-key: $ANTHROPIC_API_KEY" \
        -H "anthropic-version: 2026-10-21" \
        -H "anthropic-beta: managed-agents-2026-04-01" \
        -H "content-type: application/json" \
        -H "traceparent: $TRACEPARENT" \
        -d '{
          "events": [
            {
              "type": "user.message",
              "content": [{"type": "text", "text": "Summarize the open issues"}]
            }
          ]
        }'
      ```

      ```python Python
      import os
      import httpx2
      from opentelemetry.trace.propagation.tracecontext import TraceContextTextMapPropagator

      headers = {
          "x-api-key": os.environ["ANTHROPIC_API_KEY"],
          "anthropic-version": "2026-10-21",
          "anthropic-beta": "managed-agents-2026-04-01",
          "content-type": "application/json",
      }
      # Copy the active span's trace context into the request headers.
      TraceContextTextMapPropagator().inject(headers)

      httpx2.post(
          f"https://api.anthropic.com/v1/sessions/{os.environ['SESSION_ID']}/events",
          headers=headers,
          json={
              "events": [
                  {
                      "type": "user.message",
                      "content": [{"type": "text", "text": "Summarize the open issues"}],
                  },
              ],
          },
      )
      ```

      ```typescript TypeScript
      import { context, defaultTextMapSetter } from "@opentelemetry/api";
      import { W3CTraceContextPropagator } from "@opentelemetry/core";

      const headers: Record<string, string> = {
        "x-api-key": process.env.ANTHROPIC_API_KEY!,
        "anthropic-version": "2026-10-21",
        "anthropic-beta": "managed-agents-2026-04-01",
        "content-type": "application/json"
      };
      // Copy the active span's trace context into the request headers.
      new W3CTraceContextPropagator().inject(context.active(), headers, defaultTextMapSetter);

      await fetch(`https://api.anthropic.com/v1/sessions/${process.env.SESSION_ID}/events`, {
        method: "POST",
        headers,
        body: JSON.stringify({
          events: [
            {
              type: "user.message",
              content: [{ type: "text", text: "Summarize the open issues" }]
            }
          ]
        })
      });
      ```

      ```csharp C#
      using System.Diagnostics;
      using System.Net.Http.Json;
      using OpenTelemetry;
      using OpenTelemetry.Context.Propagation;

      using var httpClient = new HttpClient();
      using var request = new HttpRequestMessage(
          HttpMethod.Post,
          $"https://api.anthropic.com/v1/sessions/{Environment.GetEnvironmentVariable("SESSION_ID")}/events")
      {
          // JsonContent sets the content-type header.
          Content = JsonContent.Create(new
          {
              events = new[]
              {
                  new
                  {
                      type = "user.message",
                      content = new[] { new { type = "text", text = "Summarize the open issues" } },
                  },
              },
          }),
      };
      request.Headers.Add("x-api-key", Environment.GetEnvironmentVariable("ANTHROPIC_API_KEY"));
      request.Headers.Add("anthropic-version", "2026-10-21");
      request.Headers.Add("anthropic-beta", "managed-agents-2026-04-01");

      // Copy the active span's trace context into the request headers.
      new TraceContextPropagator().Inject(
          new PropagationContext(Activity.Current?.Context ?? default, Baggage.Current),
          request,
          (carrier, key, value) => carrier.Headers.Add(key, value));

      await httpClient.SendAsync(request);
      ```

      ```go Go
      import (
      	"context"
      	"net/http"
      	"os"
      	"strings"

      	"go.opentelemetry.io/otel/propagation"
      )

      func sendMessage(ctx context.Context) error {
      	body := strings.NewReader(`{
      		"events": [
      			{
      				"type": "user.message",
      				"content": [{"type": "text", "text": "Summarize the open issues"}]
      			}
      		]
      	}`)
      	req, err := http.NewRequestWithContext(ctx, http.MethodPost,
      		"https://api.anthropic.com/v1/sessions/"+os.Getenv("SESSION_ID")+"/events", body)
      	if err != nil {
      		return err
      	}
      	req.Header.Set("x-api-key", os.Getenv("ANTHROPIC_API_KEY"))
      	req.Header.Set("anthropic-version", "2026-10-21")
      	req.Header.Set("anthropic-beta", "managed-agents-2026-04-01")
      	req.Header.Set("content-type", "application/json")

      	// Copy the active span's trace context into the request headers.
      	propagation.TraceContext{}.Inject(ctx, propagation.HeaderCarrier(req.Header))

      	resp, err := http.DefaultClient.Do(req)
      	if err != nil {
      		return err
      	}
      	return resp.Body.Close()
      }
      ```

      ```java Java
      import io.opentelemetry.api.trace.propagation.W3CTraceContextPropagator;
      import io.opentelemetry.context.Context;
      import java.net.URI;
      import java.net.http.HttpClient;
      import java.net.http.HttpRequest;
      import java.net.http.HttpResponse;

      void main() throws Exception {
          var request = HttpRequest.newBuilder(URI.create(
                  "https://api.anthropic.com/v1/sessions/" + System.getenv("SESSION_ID") + "/events"))
              .header("x-api-key", System.getenv("ANTHROPIC_API_KEY"))
              .header("anthropic-version", "2026-10-21")
              .header("anthropic-beta", "managed-agents-2026-04-01")
              .header("content-type", "application/json")
              .POST(HttpRequest.BodyPublishers.ofString("""
                  {
                    "events": [
                      {
                        "type": "user.message",
                        "content": [{"type": "text", "text": "Summarize the open issues"}]
                      }
                    ]
                  }
                  """));

          // Copy the active span's trace context into the request headers.
          W3CTraceContextPropagator.getInstance()
              .inject(Context.current(), request, HttpRequest.Builder::header);

          HttpClient.newHttpClient().send(request.build(), HttpResponse.BodyHandlers.ofString());
      }
      ```

      ```php PHP
      use OpenTelemetry\API\Trace\Propagation\TraceContextPropagator;

      $headers = [
          'x-api-key' => getenv('ANTHROPIC_API_KEY'),
          'anthropic-version' => '2026-10-21',
          'anthropic-beta' => 'managed-agents-2026-04-01',
          'content-type' => 'application/json',
      ];
      // Copy the active span's trace context into the request headers.
      TraceContextPropagator::getInstance()->inject($headers);

      $ch = curl_init('https://api.anthropic.com/v1/sessions/' . getenv('SESSION_ID') . '/events');
      curl_setopt_array($ch, [
          CURLOPT_RETURNTRANSFER => true,
          CURLOPT_HTTPHEADER => array_map(
              static fn ($name, $value) => "$name: $value",
              array_keys($headers),
              $headers,
          ),
          CURLOPT_POSTFIELDS => json_encode([
              'events' => [
                  [
                      'type' => 'user.message',
                      'content' => [
                          ['type' => 'text', 'text' => 'Summarize the open issues'],
                      ],
                  ],
              ],
          ]),
      ]);
      curl_exec($ch);
      ```

      ```ruby Ruby
      require "json"
      require "net/http"
      require "opentelemetry"

      headers = {
        "x-api-key" => ENV.fetch("ANTHROPIC_API_KEY"),
        "anthropic-version" => "2026-10-21",
        "anthropic-beta" => "managed-agents-2026-04-01",
        "content-type" => "application/json"
      }
      # Copy the active span's trace context into the request headers.
      OpenTelemetry::Trace::Propagation::TraceContext.text_map_propagator.inject(headers)

      Net::HTTP.post(
        URI("https://api.anthropic.com/v1/sessions/#{ENV.fetch("SESSION_ID")}/events"),
        {
          events: [
            {
              type: "user.message",
              content: [{type: "text", text: "Summarize the open issues"}]
            }
          ]
        }.to_json,
        headers
      )
      ```

      ```rust Rust
      // cargo add reqwest --features json
      use std::{collections::HashMap, env};

      use opentelemetry::propagation::TextMapPropagator;
      use opentelemetry_sdk::propagation::TraceContextPropagator;
      use reqwest::header::HeaderMap;
      use serde_json::json;

      #[tokio::main]
      async fn main() -> anyhow::Result<()> {
          // Copy the active span's trace context into the request headers.
          let mut trace_headers = HashMap::new();
          TraceContextPropagator::new().inject(&mut trace_headers);

          let session_id = env::var("SESSION_ID")?;
          let url = format!("https://api.anthropic.com/v1/sessions/{session_id}/events");
          let body = json!({
              "events": [
                  {
                      "type": "user.message",
                      "content": [{ "type": "text", "text": "Summarize the open issues" }],
                  },
              ],
          });
          reqwest::Client::new()
              .post(url)
              .header("x-api-key", env::var("ANTHROPIC_API_KEY")?)
              .header("anthropic-version", "2026-10-21")
              .header("anthropic-beta", "managed-agents-2026-04-01")
              .headers(HeaderMap::try_from(&trace_headers)?)
              .json(&body)
              .send()
              .await?;
          Ok(())
      }
      ```
    </CodeGroup>
  </Tab>
</Tabs>

## Next steps

<CardGroup cols={2}>
  <Card title="Set up SDK tracing" icon="code-brackets" href="https://platform.claude.com/docs/en/manage-claude/opentelemetry/sdk">
    Get observability into your client.
  </Card>

  <Card title="See example traces" icon="sitemap" href="https://platform.claude.com/docs/en/manage-claude/opentelemetry#example-traces-and-how-to-read-them">
    Follow a request from your client into the Claude API.
  </Card>
</CardGroup>

## Migrate from the beta

Requests that send the `anthropic-beta: telemetry-destinations-2026-08-11` header keep working, including those from the SDK and CLI versions released during the beta. Their responses keep the beta’s field names. To migrate, remove the header and use the new names:

| In the beta | Without the header |
| ----- | ----- |
| `delivery_health.last_error` | `delivery_health.traces.last_error` |
| `delivery_health.last_success_at` | `delivery_health.traces.last_success_at` |
| `delivery_health.last_error_at` | `delivery_health.traces.last_error_at` |
| `id` in the response to a delete request | `telemetry_destination_id` |

If you use the SDK or the CLI, upgrade it and move your calls out of `beta`. In the upgraded versions, the methods under `beta` remain but send no header, so they also return only the new names.

To migrate queries that read a compaction’s model or token usage from [`anthropic.compaction`](https://platform.claude.com/docs/en/api/opentelemetry/spans#anthropic-compaction) spans, use the [`anthropic.model_request`](https://platform.claude.com/docs/en/api/opentelemetry/spans#anthropic-model-request) spans under them.

## Delivery and health

The following rules apply to the spans that the API sends to your destinations.

* **At least once:** A destination can receive the same span more than once. To remove duplicates, use the trace ID and span ID.
* **Best effort:** A span can be lost before delivery. The API can’t send a lost span again.
* **Compression:** The API compresses requests with gzip and sets the header `Content-Encoding: gzip`. If your endpoint answers a compressed request with a `400`, `406`, `415`, or `422` response, the API sends the same spans again right away without compression. It then usually sends that destination’s later requests without compression for about a day.
* **Retries:** The API retries a delivery later, a limited number of times, after a timeout, a connection, TLS, or DNS failure, an invalid address, or a `408`, `429`, or `5xx` response. It doesn’t retry other failures.
* **Source addresses:** On Claude Platform on AWS, the IP addresses that deliveries come from can change. Authenticate deliveries with a request header, not an IP allowlist.
* **Timeouts:** For each request, your endpoint must complete the TLS handshake within 5 seconds and send the response headers within 5 seconds. Each delivery times out after 10 seconds in total, including any resend.
* **User agent:** Each request has the header `User-Agent: Claude-Platform`.

The **Delivery** column shows each destination’s state. The state can be up to a minute late.

| Delivery state | Meaning |
| ----- | ----- |
| **Healthy** | The last delivery succeeded. |
| **Failing** | The last delivery failed. To see the error, hover over **Failing**. |
| **No data** | The API hasn’t tried a delivery yet. |
| **Disabled** | The destination doesn’t receive spans. To see why, hover over **Disabled**. |

The API disables a destination when:

* The endpoint sends a `3xx` redirect.
* All deliveries fail for 24 hours.

While a destination is disabled, the API drops the spans for it, and they aren’t sent after you enable it again. To resume export, fix the cause, then click the destination on the [OpenTelemetry settings page](https://platform.claude.com/settings/opentelemetry) in the Console while the **Workspace** filter shows **All**. Check the fix with **Send test**, then click **Enable**. Export starts again within about a minute. Until the next delivery, the **Delivery** column can still show **Failing** with the old error.

To change a destination, open its page the same way, change its settings, and click **Save**. You can also click **Disable** or **Enable** there, or **Delete** in the **More actions** menu. Deliveries stop within about a minute after you disable or delete a destination. If you change the host of the **OTLP endpoint URL**, enter the header values again. If the destination has a **Traces endpoint URL**, give it the same new host, or clear it.

### Email notifications

Your organization’s admins can get an email when someone adds a destination or changes where or what it sends. They can also get one when a destination’s deliveries keep failing or the API disables it.

## Limits

| Limit | Value |
| ----- | ----- |
| Destinations for each organization, including disabled ones | 10 |
| Workspaces that you select for a destination | 1,000 |
| Request headers for each destination | 20 |
| Length of a header name | 128 bytes |
| Length of a header value | 4,096 bytes |
| Length of all header names and values together | 16,384 bytes |
| Length of an endpoint URL | 2,048 characters |

## Troubleshooting

| Problem | What to check |
| ----- | ----- |
| No API spans | The workspace needs an enabled destination that covers it. See [Choose workspaces for a destination](https://platform.claude.com/docs/en/manage-claude/opentelemetry/api#choose-workspaces-for-a-destination). After a destination starts covering a workspace, spans from that workspace can take up to a minute to arrive. The API emits no span for a request whose `traceparent` header has the sampled flag off. |
| On the Claude API, a request to add, change, or delete a destination fails | Leave `ANTHROPIC_API_KEY` unset, because the SDK and the CLI send it instead of your sign-in or token. |
| The **Delivery** column shows **Failing** | Hover over it to see the last error. To find the likely cause, see [Delivery errors](https://platform.claude.com/docs/en/manage-claude/opentelemetry/api#delivery-errors). |
| The **Delivery** column shows **Disabled** | Hover over it to see why. For the reasons, see [when the API disables a destination](https://platform.claude.com/docs/en/manage-claude/opentelemetry/api#delivery-and-health). |
| Spans have no prompts or responses, but the destination is set to **Full content** | Your organization might have a HIPAA or FERPA data-handling restriction with Anthropic. See [Content modes](https://platform.claude.com/docs/en/manage-claude/opentelemetry#choose-a-content-mode). |

### Delivery errors

When a delivery fails, the **Delivery** column shows **Failing**. Hover over it to see the error, then find the likely cause:

| Error | Likely cause |
| ----- | ----- |
| HTTP error (status 401) or HTTP error (status 403) | A wrong authentication header |
| HTTP error (status 404) | A wrong path in the **OTLP endpoint URL** or the **Traces endpoint URL** |
| Invalid address | The endpoint’s hostname doesn’t exist or doesn’t resolve to a public IP address |
| Temporary DNS failure | The DNS lookup of the endpoint’s hostname failed, for example because its DNS server returned an error |
| TLS failure | A TLS problem, for example with the endpoint’s certificate |
| Timeout | The endpoint didn’t respond in time. See [the delivery timeouts](https://platform.claude.com/docs/en/manage-claude/opentelemetry/api#delivery-and-health) |
| Connection failure | The API couldn’t connect to the endpoint |
| Redirect (status 3xx) | The endpoint redirected the request. The API doesn’t follow redirects, so use the URL it redirects to |
| HTTP error (status 408, 429, or 5xx) | The endpoint was overloaded, limited the rate of requests, or had an error |
| HTTP error (another 4xx status) | The endpoint refused the request, for example because of its size or format |

## Technical details

### Trace context for MCP servers

To put your MCP server’s spans under the API’s spans, use the W3C `traceparent` that the API sends in [`params._meta`](https://modelcontextprotocol.io/seps/414-request-meta) of requests such as `tools/call`. In a `tools/call` request, it references the [MCP client span](https://platform.claude.com/docs/en/api/opentelemetry/spans#mcp-client-spans).

This works for servers that you connect with the [Messages API’s MCP connector](https://platform.claude.com/docs/en/agents-and-tools/mcp-connector) or the [Managed Agents MCP connector](https://platform.claude.com/docs/en/managed-agents/mcp-connector). The API sends the `traceparent` when your request has a `traceparent` header or a destination receives its spans. If your header’s sampled flag is off, the API still sends the `traceparent` and keeps the flag. Your server can then tell whether to record its own spans.

## Availability

API tracing is available on every model and eligible for zero data retention.

### API support

#### Claude API, [Claude Platform on AWS](https://platform.claude.com/docs/en/build-with-claude/claude-platform-on-aws), [Claude Models on Google Cloud (Anthropic managed)](https://platform.claude.com/docs/en/build-with-claude/claude-models-on-google-cloud/anthropic-managed)

| API | Status | Models |
| ----- | ----- | ----- |
| [Messages API](https://platform.claude.com/docs/en/build-with-claude/working-with-messages) | Available | [All models](https://platform.claude.com/docs/en/models/overview) |
| [Managed Agents](https://platform.claude.com/docs/en/managed-agents/overview) | Available | All models |

### Data handling

[Data handling overview](https://platform.claude.com/docs/en/manage-claude/api-and-data-retention#feature-eligibility)

| Item | Zero data retention | HIPAA |
| ----- | ----- | ----- |
| Status | Eligible (restrictions apply to [Covered Models](https://platform.claude.com/docs/en/manage-claude/api-and-data-retention#model-specific-data-retention-requirements)) | Not eligible |
| Details | Spans have the same ZDR eligibility as the feature that produces them. HIPAA organizations can export metadata. SDK spans go directly from your environment to your exporter. After delivery, the data is held by the service that you chose, outside Anthropic, under that service’s retention and access controls. | HIPAA organizations can export metadata. |

Applicable endpoints:

* `/v1/messages`

Claude Managed Agents isn’t eligible for zero data retention.
